# Changelog

## 0.2.194

### New Features

- **`wait_for_background_agents` option**: When enabled, `receive_response()` keeps reading after a `ResultMessage` while background sub-agents are still running, yielding their results as they finish. Without it, background work started by Claude could be silently lost on `disconnect()`. The SDK now also logs a warning when it has to stop a CLI that is still running (#1620)
- **`ask_when_auto_mode_cannot_check` option**: In auto permission mode, when the CLI cannot reach the safety check, tool calls that need it are refused. With this option on, those calls go to `can_use_tool` instead, with `context.auto_mode_unchecked` set to `True`, so a person can decide. Off by default (#1626)

### Bug Fixes

- **Fixed `ClosedResourceError` on disconnect during message loop**: Calling `disconnect()` while a `receive_response()` or `receive_messages()` loop is handling a message no longer raises `anyio.ClosedResourceError`. The loop now ends cleanly in every case (#1635)

### Internal/Other Changes

- Updated bundled Claude CLI from 2.1.345 to 2.1.347

## 0.2.178

### Internal/Other Changes

- Updated bundled Claude CLI to version 2.1.318

## 0.2.177

### New Features

- **`on_failure` option for `HookMatcher`**: Control what happens when a hook callback fails. Set `on_failure="block"` to block the action when a callback raises, returns `None`, or returns a value the CLI rejects. Defaults to `"continue"` (treat failure as no decision). Requires a CLI version that supports this option; connecting to an older CLI with `on_failure="block"` raises `CLIConnectionError` (#1460)

### Internal/Other Changes

- Updated bundled Claude CLI to version 2.1.317
- Tests: e2e tests now accept either `Bash` or `PowerShell` tool in shell-dependent tests, fixing intermittent failures on Windows (#1467)

## 0.2.176

### Internal/Other Changes

- Updated bundled Claude CLI to version 2.1.316

## 0.2.175

### Internal/Other Changes

- Updated bundled Claude CLI to version 2.1.314
- CI: raised PyPI project size limit guard from 50 GiB to 150 GiB to match the new quota granted by PyPI (#1455)

## 0.2.174

### Internal/Other Changes

- Updated bundled Claude CLI to version 2.1.310

## 0.2.173

### Internal/Other Changes

- Updated bundled Claude CLI to version 2.1.309

## 0.2.172

### Internal/Other Changes

- Updated bundled Claude CLI to version 2.1.308

## 0.2.171

### Internal/Other Changes

- Updated bundled Claude CLI to version 2.1.307

## 0.2.170

### Bug Fixes

- **Fixed parallel tool calls missing from session messages**: `get_session_messages` and `get_session_messages_from_store` now return every tool call and result from turns that ran tools in parallel. Previously only one branch of the forked transcript was followed, dropping some calls and results (#1422)

### Internal/Other Changes

- Updated bundled Claude CLI to version 2.1.306
- CI: release uploads to PyPI now use trusted publishing (GitHub OIDC) instead of a long-lived API token (#1418)

## 0.2.169

### Documentation

- Clarified that `include_hook_events` does not suppress `SessionStart` and `Setup` hook events, which the CLI emits regardless of the setting (#1336)

### Internal/Other Changes

- Updated bundled Claude CLI to version 2.1.305
- CI: hash-pinned the release build tools (`build`, `twine`, `wheel`, `hatchling`) so a tampered or unexpected download stops the job (#1415)

## 0.2.168

### Internal/Other Changes

- Updated bundled Claude CLI to version 2.1.301

## 0.2.167

### Internal/Other Changes

- Updated bundled Claude CLI to version 2.1.300

## 0.2.166

### New Features

- **Hook-specific output types**: Added typed output classes and missing input fields for hooks, giving hook implementations precise type information instead of untyped dicts (#1331)
- **`SystemInitData` TypedDict**: The init system message payload is now fully typed via `SystemInitData`, along with nested types `SystemInitMcpServer`, `SystemInitPlugin`, `SystemInitPluginError`, and `FastModeState`/`FastModeDisabledReason` literals. Use `cast(SystemInitData, msg.data)` to access typed fields like `capabilities`, `model`, `mcp_servers`, and more (#1332)

### Bug Fixes

- **Fixed `SandboxSettings.ignoreViolations` type**: Changed from a `TypedDict` with `file`/`network` keys to `dict[str, list[str]]` to match the CLI's actual schema — a map from command-pattern substring to violation-text substrings. The old type caused `"file"` and `"network"` to be interpreted as command patterns, and strict type checkers rejected the correct `{"*": [...]}` shape (#1380)

### Internal/Other Changes

- Updated bundled Claude CLI to version 2.1.299

## 0.2.165

### Internal/Other Changes

- Updated bundled Claude CLI to version 2.1.294
- CI: alert Slack when a release is blocked or fails (#1368)

## 0.2.164

### Internal/Other Changes

- Updated bundled Claude CLI to version 2.1.292
- CI: security hardening for GitHub Actions workflows that call Claude — egress-firewall runner, network allow list, auto permission mode, and a check workflow to enforce them (#1329)
- CI: raised PyPI per-file limit guard to 250 MiB to match the updated project limit (#1366)
- Tests: fixed thinking-deltas e2e test for CLI 2.1.287+ by using explicit thinking display options (#1367)

## 0.2.163

### Internal/Other Changes

- Updated bundled Claude CLI to version 2.1.286
- CI: pinned the model for issue triage to fix failures caused by the CLI's new default model (#1328)

## 0.2.162

### Internal/Other Changes

- Updated bundled Claude CLI to version 2.1.285

## 0.2.161

### Internal/Other Changes

- Updated bundled Claude CLI to version 2.1.284

## 0.2.160

### Bug Fixes

- **Fixed follow-up turns failing after background subagents**: When using `query()` with hooks, `can_use_tool`, or SDK MCP servers, stdin was closed too early if a subagent finished just before the turn's result arrived. Follow-up turns would then fail with "Stream closed" and the model would report the tool as refused. The SDK now listens for the CLI's `session_state_changed` messages and keeps stdin open until the CLI reports `idle`, matching the TypeScript SDK's behavior. A bounded wait ceiling (configurable via `CLAUDE_CODE_PRINT_BG_WAIT_CEILING_MS`, default 10 minutes) prevents indefinite hangs. Older CLIs without state events fall back to the previous close-at-first-result behavior. (#1190, #1279)

### Documentation

- Aligned docstrings with the code and fixed docstring formatting (#1293)

### Internal/Other Changes

- Updated bundled Claude CLI to version 2.1.283
- CI: skip wheels over PyPI's per-file limit instead of failing the release (#1309)

## 0.2.159

### Internal/Other Changes

- Updated bundled Claude CLI to version 2.1.281
- Pinned default model for e2e tests to `claude-opus-5` to work around CI failures with the CLI's new default model (#1287)

## 0.2.158

### New Features

- **`verbatim_prompts` option**: Added `ClaudeAgentOptions.verbatim_prompts` (default `False`). When `True`, user messages are delivered to the CLI exactly as written — no `@path` file expansion and no slash-command dispatch. This prevents untrusted text inlined into prompts from triggering unintended file reads or command execution. Works with `query()`, `ClaudeSDKClient.connect()`, and `ClaudeSDKClient.query()` for both string and async-iterable prompts. Requires CLI 2.1.248+; a warning is logged on older CLIs. (#1269)

### Internal/Other Changes

- Updated bundled Claude CLI to version 2.1.280
- CI improvements: recompressed wheels and raised the PyPI pre-flight threshold (#1283)

## 0.2.156

### Internal/Other Changes

- Updated bundled Claude CLI to version 2.1.276

## 0.2.155

### Internal/Other Changes

- Updated bundled Claude CLI to version 2.1.275

## 0.2.154

### Internal/Other Changes

- Updated bundled Claude CLI to version 2.1.274

## 0.2.153

### New Features

- **`snapshot` option for system prompts**: Added a `snapshot` field to `SystemPromptPreset` and a new `SystemPromptCustom` typed dict. When `snapshot` is True, the session keeps the system prompt recorded on its first request, improving prompt-caching behavior across resumed sessions. When False, the prompt is rebuilt on every request, useful for iterating on `append` text. Requires CLI 2.1.257+ (#1268)

### Internal/Other Changes

- Updated bundled Claude CLI to version 2.1.273

## 0.2.152

### Internal/Other Changes

- Updated bundled Claude CLI to version 2.1.259

## 0.2.151

### Internal/Other Changes

- Updated bundled Claude CLI to version 2.1.258

## 0.2.150

### Internal/Other Changes

- Updated bundled Claude CLI to version 2.1.257

## 0.2.149

### Internal/Other Changes

- Updated bundled Claude CLI to version 2.1.252

## 0.2.148

### Internal/Other Changes

- Updated bundled Claude CLI to version 2.1.251

## 0.2.147

### Internal/Other Changes

- Updated bundled Claude CLI to version 2.1.250

## 0.2.146

### Internal/Other Changes

- Updated bundled Claude CLI to version 2.1.248

## 0.2.145

### Internal/Other Changes

- Updated bundled Claude CLI to version 2.1.247

## 0.2.144

### Internal/Other Changes

- Updated bundled Claude CLI to version 2.1.246

## 0.2.143

### Internal/Other Changes

- Updated bundled Claude CLI to version 2.1.238

## 0.2.142

### Internal/Other Changes

- Updated bundled Claude CLI to version 2.1.237

## 0.2.141

### Internal/Other Changes

- Updated bundled Claude CLI to version 2.1.236

## 0.2.140

### New Features

- **MCP 2.x support for in-process SDK MCP servers**: The SDK now supports `mcp` 2.x alongside 1.x (dependency widened to `mcp>=1.23.0,<3.0.0`). In-process servers are served over mcp's own in-memory transport instead of hand-rolled JSON-RPC dispatch, so hand-built `mcp.server.Server` instances now work at full fidelity — resources, prompts, and all result content types reach the CLI verbatim. Tool cancellation on interrupt is supported on mcp 2.x. `claude_agent_sdk.ToolAnnotations` accepts both camelCase and snake_case hint names on every mcp version (#1218)
- **`forward_subagent_text` option**: New `forward_subagent_text` boolean on `ClaudeAgentOptions` forwards a subagent's text and thinking blocks as messages in the stream, so consumers can render the full nested transcript. Matches the TypeScript SDK's `forwardSubagentText` (#1206)
- **`ResultError` exception with structured error payload**: When the CLI exits after a terminal error result, the SDK now raises `ResultError` (a subclass of `ProcessError`) instead of a bare "exit code 1" error. Carries `subtype`, `errors`, `result`, `api_error_status`, `terminal_reason`, `session_id`, and the raw `data` dict so callers can branch on failure reason without string matching. New exported types: `ResultError` (#1205)
- **`can_use_tool` callback support for `query()` and string prompts**: The `can_use_tool` permission callback now works with string prompts (not just `ClaudeSDKClient`), and stdin is kept open so the CLI can send permission requests over the control protocol (#1204)

### Bug Fixes

- **Recover `parent_tool_use_id` when reading subagent transcripts**: `get_subagent_messages()` and `get_subagent_messages_from_store()` now recover the `parent_tool_use_id` from the subagent's metadata, linking each subagent's messages to the Agent `tool_use` block in the parent session. `SessionMessage` also gains a `parent_agent_id` field for the spawning agent's id (#1207)

### Internal/Other Changes

- Updated bundled Claude CLI to version 2.1.235

## 0.2.139

### Internal/Other Changes

- Updated bundled Claude CLI to version 2.1.233

## 0.2.138

### Internal/Other Changes

- Updated bundled Claude CLI to version 2.1.232

## 0.2.137

### New Features

- **`ConversationResetMessage` for conversation reset events**: The SDK now surfaces the CLI's `conversation_reset` frame as a `ConversationResetMessage` dataclass, letting applications detect when a `/clear` or other transcript-discarding flow resets the conversation mid-session. Includes `new_conversation_id`, `uuid`, and `session_id` fields. This widens the `Message` union — code that exhaustively matches with `assert_never` will need updating (#1196)
- **Message origin on `UserMessage` and `ResultMessage`**: New `origin: MessageOrigin | None` field on `UserMessage` and `ResultMessage` surfaces why a turn was initiated — distinguishing application-submitted prompts (`"human"`) from background-task notifications, scheduled triggers, peer messages, and other session-injected turns. New exported types: `MessageOrigin`, `MessageOriginKind`, `TaskNotificationOriginSubkind` (#1199)
- **`resume_session_at` / `resume_drops_turn` options for truncating resume**: `ClaudeAgentOptions` now supports `resume_session_at` (fork a session at an earlier transcript entry) and `resume_drops_turn` (validate that only entries from a specific turn are discarded). Enables safe rewind-to-before-last-prompt without silently dropping unobserved messages (#1198)

### Bug Fixes

- **Seed `settings.json` into temp config dir on `SessionStore` resume**: Resuming from a `SessionStore` now copies `settings.json` and `cowork_settings.json` into the temporary config directory, preserving `apiKeyHelper` auth, user hooks, env vars, and permissions. Previously, hosts authenticating solely via `apiKeyHelper` would fail with "Not logged in" on resume (#1197)
- **Improved error messages for failed resume**: When the CLI rejects a resume (e.g. nonexistent session or `resume_drops_turn` guard failure), pending control requests like `initialize()` now receive the actual error text instead of a generic "Command failed with exit code 1" (#1198)

### Internal/Other Changes

- Updated bundled Claude CLI to version 2.1.229

## 0.2.136

### Internal/Other Changes

- Updated bundled Claude CLI to version 2.1.228

## 0.2.135

### Internal/Other Changes

- Updated bundled Claude CLI to version 2.1.227

## 0.2.134

### Internal/Other Changes

- Updated bundled Claude CLI to version 2.1.226

## 0.2.133

### Internal/Other Changes

- Updated bundled Claude CLI to version 2.1.225

## 0.2.132

### Internal/Other Changes

- Updated bundled Claude CLI to version 2.1.224

## 0.2.131

### Internal/Other Changes

- Updated bundled Claude CLI to version 2.1.223

## 0.2.130

### Internal/Other Changes

- Updated bundled Claude CLI to version 2.1.222

## 0.2.129

### Breaking Changes

- **Skill name validation in `ClaudeAgentOptions.skills`**: Skill names containing parentheses, commas, control characters, wildcards (`*`, `:*`), leading `/`, surrounding whitespace, or surrogate code points now raise `ValueError` at connect time. `skills=["plugin:*"]` and `skills=["*"]` should be replaced with `skills="all"` or a `Skill(...)` rule in `allowed_tools`. Names with leading whitespace or `/` previously built rules that could never match (silently disabling the skill) and now raise explicitly (#1145)

### Bug Fixes

- **Validated skill names to prevent `--allowedTools` injection**: Skill names from `ClaudeAgentOptions(skills=[...])` were passed unchecked into the CLI's `--allowedTools` value, which splits on commas and spaces. A crafted name could inject extra permission rules. The transport now validates each name and rejects delimiter-carrying or malformed values (#1145)

### Internal/Other Changes

- Updated bundled Claude CLI to version 2.1.221

## 0.2.128

### Internal/Other Changes

- Updated bundled Claude CLI to version 2.1.220

## 0.2.127

### Bug Fixes

- **Fixed premature stdin closure when background tasks are in flight**: `query()` no longer closes stdin on the first `result` frame when background tasks (e.g. `run_in_background: true` subagents) are still running. Previously, closing stdin too early caused SDK-MCP tool calls from background tasks to fail with `"Stream closed"` and silently bypassed PreToolUse hooks. Stdin now stays open until all in-flight tasks complete and the final result frame arrives (#1103)

### Internal/Other Changes

- Updated bundled Claude CLI to version 2.1.219

## 0.2.126

### New Features

- **`terminal_reason` on ResultMessage**: `ResultMessage.terminal_reason` now surfaces why the query loop ended (`"completed"`, `"max_turns"`, `"aborted_streaming"`, `"aborted_tools"`, etc.). A value of `"aborted_streaming"` or `"aborted_tools"` means the turn was cancelled via `ClaudeSDKClient.interrupt()`. Mirrors the TypeScript SDK's `SDKResultMessage.terminal_reason` (#1142)
- **Typed `model_usage` on ResultMessage**: `ResultMessage.model_usage` is now typed as `dict[str, ModelUsage]` instead of `dict[str, Any]`, with a new `ModelUsage` TypedDict that mirrors the TypeScript SDK's shape. Includes optional `canonicalModel` and `provider` fields for stable model identification across provider-specific aliases (#1143)

### Internal/Other Changes

- Updated bundled Claude CLI to version 2.1.218

## 0.2.125

### Internal/Other Changes

- Updated bundled Claude CLI to version 2.1.217

## 0.2.124

### Bug Fixes

- **Refused batch script CLI spawning on Windows**: Blocked spawning `.bat`/`.cmd` CLI scripts (including npm's `claude.cmd` shim) on Windows to prevent command injection via cmd.exe metacharacter re-parsing (BatBadBut / CVE-2024-27980 class). Windows users relying on the npm shim should switch to the native installer, an explicit `claude.exe` path, or a platform wheel that bundles the CLI (#1127)
- **Windows cmd.exe metacharacter rejection**: `resume` and `session_id` values containing cmd.exe metacharacters (`& | < > ^ % ! "`) or newlines now raise `ValueError` on Windows, preventing injection even if a cmd.exe hop is reintroduced. POSIX behavior is unchanged (#1127)
- **Dash-prefixed `extra_args` value binding**: `extra_args` now uses `--flag=value` form when the value starts with `-`, preventing a dash-leading value from being misinterpreted as a separate CLI flag (#1127)

### Internal/Other Changes

- Updated bundled Claude CLI to version 2.1.216

## 0.2.123

### Internal/Other Changes

- Updated bundled Claude CLI to version 2.1.215

## 0.2.122

### Internal/Other Changes

- Updated bundled Claude CLI to version 2.1.214

## 0.2.121

### Bug Fixes

- **Fixed argv flag injection via `resume` and `session_id` options**: `--resume` and `--session-id` are now passed as single `=`-joined argv tokens (e.g. `--resume=<value>`) so that a dash-prefixed value is never misinterpreted as an independent CLI flag (#1123)

### Internal/Other Changes

- **Hardened build scripts against command injection via `CLAUDE_CLI_VERSION`**: Added version validation (`_cli_version_validation.py`) and eliminated shell interpolation in `download_cli.py` and `update_cli_version.py` so that a malformed version string cannot inject shell or Python code during builds (#1117)
- CI now lints and typechecks `scripts/` alongside `src/` and `tests/`
- CI CLI install steps now fail properly when `curl` errors (added `shell: bash` for `pipefail`)
- Updated bundled Claude CLI to version 2.1.212

## 0.2.120

### Internal/Other Changes

- Updated bundled Claude CLI to version 2.1.211

## 0.2.119

### Internal/Other Changes

- Updated bundled Claude CLI to version 2.1.210

## 0.2.118

### Internal/Other Changes

- Updated bundled Claude CLI to version 2.1.209

## 0.2.117

### Bug Fixes

- **Escaped untrusted fields in Slack issue notification workflow**: Fixed the Slack notification workflow to properly escape issue titles and usernames using `jq` instead of bash substitution, preventing malformed JSON payloads and mrkdwn injection from specially crafted issue titles (#1116)

### Internal/Other Changes

- Updated bundled Claude CLI to version 2.1.208

## 0.2.116

### Internal/Other Changes

- Updated bundled Claude CLI to version 2.1.207
- Fixed CI workspace trust so Claude Code honors project-scoped permission grants in checkout directories (#1085)

## 0.2.115

### Internal/Other Changes

- Updated bundled Claude CLI to version 2.1.206

## 0.2.114

### Internal/Other Changes

- Updated bundled Claude CLI to version 2.1.205

## 0.2.113

### Internal/Other Changes

- Updated bundled Claude CLI to version 2.1.204

## 0.2.112

### Internal/Other Changes

- Updated bundled Claude CLI to version 2.1.203

## 0.2.111

### Bug Fixes

- **Zombie CLI subprocess prevention**: Shielded subprocess cleanup from asyncio cancellation so `SIGTERM`/`SIGKILL` teardown always runs, preventing orphaned `claude` child processes when the parent task is cancelled (#1082)
- **Silent whitespace loss on large NDJSON lines**: Fixed the NDJSON parser silently dropping whitespace when a single line exceeded the 64 KiB stream buffer, which could corrupt tool output or assistant message content (#1083)
- **TypeError on non-dict message content**: Fixed an uncaught `TypeError` when the CLI emits a message whose `content` field is a plain string or other non-dict value instead of the expected list of content blocks (#1058)
- **`can_use_tool` shadowed by `allowed_tools`**: Added a runtime warning when a `can_use_tool` callback is registered alongside `allowed_tools` or `bypassPermissions`, which silently prevents the callback from ever firing (#1081)

### Internal/Other Changes

- Updated bundled Claude CLI to version 2.1.202
- Fixed e2e stderr test flakiness by running the query from a clean working directory (#1084)

## 0.2.110

### Internal/Other Changes

- Updated bundled Claude CLI to version 2.1.191

## 0.2.109

### Internal/Other Changes

- Updated bundled Claude CLI to version 2.1.190

## 0.2.108

### Internal/Other Changes

- Updated bundled Claude CLI to version 2.1.187

## 0.2.107

### Internal/Other Changes

- Updated bundled Claude CLI to version 2.1.186

## 0.2.106

### Internal/Other Changes

- Updated bundled Claude CLI to version 2.1.185

## 0.2.105

### Internal/Other Changes

- Updated bundled Claude CLI to version 2.1.183

## 0.2.104

### Internal/Other Changes

- Updated bundled Claude CLI to version 2.1.181

## 0.2.103

### Internal/Other Changes

- Updated bundled Claude CLI to version 2.1.179

## 0.2.102

### Internal/Other Changes

- Updated bundled Claude CLI to version 2.1.178

## 0.2.101

### Bug Fixes

- **Typed `task_updated` lifecycle events**: Exposed terminal `system/task_updated` events as typed `TaskUpdatedMessage` with `task_id`, `patch`, `status`, `session_id`, and `uuid` fields. Consumers tracking active background tasks no longer hang when a task finishes via a `task_updated` message without a corresponding `TaskNotificationMessage`. Added `TaskUpdatedStatus` type and `TERMINAL_TASK_STATUSES` frozenset for reliable active-task bookkeeping (#1016)

### Internal/Other Changes

- Updated bundled Claude CLI to version 2.1.177

## 0.2.100

### Internal/Other Changes

- Updated bundled Claude CLI to version 2.1.176

## 0.2.99

### Internal/Other Changes

- Updated bundled Claude CLI to version 2.1.175

## 0.2.98

### Internal/Other Changes

- Updated bundled Claude CLI to version 2.1.174

## 0.2.97

### Internal/Other Changes

- Updated bundled Claude CLI to version 2.1.173

## 0.2.96

### Bug Fixes

- Pinned `mcp` dependency below 2.0.0 to prevent incompatible breaking changes (#1028)

### Internal/Other Changes

- Updated bundled Claude CLI to version 2.1.172

## 0.2.95

### Internal/Other Changes

- Updated bundled Claude CLI to version 2.1.170

## 0.2.94

### Internal/Other Changes

- Updated bundled Claude CLI to version 2.1.169

## 0.2.93

### Internal/Other Changes

- Updated bundled Claude CLI to version 2.1.167

## 0.2.92

### Internal/Other Changes

- Updated bundled Claude CLI to version 2.1.166

## 0.2.91

### Internal/Other Changes

- Switched test suite from `pytest-asyncio` to anyio's pytest plugin, running every async test under both asyncio and trio backends to catch backend-specific regressions in CI (#1021)
- Updated bundled Claude CLI to version 2.1.165

## 0.2.90

### Internal/Other Changes

- Updated bundled Claude CLI to version 2.1.163

## 0.2.89

### Internal/Other Changes

- Updated bundled Claude CLI to version 2.1.162

## 0.2.88

### Bug Fixes

- **Trio compatibility for session stores**: Ported `session_store` code paths (`TranscriptMirrorBatcher`, `session_resume`, `sessions`) from raw `asyncio` primitives to `anyio`, fixing a crash (`TypeError: trio.run received unrecognized yield message`) when passing `session_store=` to `query()` or `ClaudeSDKClient` under trio (#990)

### Internal/Other Changes

- Switched e2e CI jobs (`test-e2e`, `test-e2e-docker`, `test-examples`) from static API key to workload identity federation, using short-lived OIDC tokens with automatic refresh (#1018)
- Updated bundled Claude CLI to version 2.1.161

## 0.2.87

### Internal/Other Changes

- Updated bundled Claude CLI to version 2.1.150
- Switched CI workflows from static API key to Workload Identity Federation for Claude authentication, using short-lived tokens instead of long-lived secrets (#984)

## 0.2.86

### Internal/Other Changes

- Updated bundled Claude CLI to version 2.1.149

## 0.2.85

### Internal/Other Changes

- Updated bundled Claude CLI to version 2.1.148

## 0.2.84

### Internal/Other Changes

- Updated bundled Claude CLI to version 2.1.147

## 0.2.83

### Internal/Other Changes

- Updated bundled Claude CLI to version 2.1.146

## 0.2.82

### New Features

- **`EffortLevel` type export**: Added a public `EffortLevel` type alias for Claude effort string levels (`"low"`, `"medium"`, `"high"`, `"max"`, `"xhigh"`) and exported it from the package root, making it available for downstream SDK wrappers and type annotations (#951)

### Bug Fixes

- **Stderr callback isolation**: Fixed an issue where a user-provided `stderr` callback that raises an exception would silently terminate the stderr reader loop, dropping all subsequent stderr lines for the rest of the session. Exceptions are now caught per-line so a failing callback does not prevent delivery of later lines (#932)
- **CancelledError in eager-flush done callback**: Fixed noisy `Exception in callback` log messages on shutdown when pending eager-flush tasks were cancelled. The done callback now gracefully handles `CancelledError` instead of unconditionally calling `Task.exception()` (#931)
- **Tighter `permission_suggestions` type**: Replaced `list[Any] | None` with `list[dict[str, Any]] | None` on `SDKControlPermissionRequest.permission_suggestions`, enabling proper type-checking on consumers of that field (#955)

### Documentation

- Clarified that `hooks` dispatch for a given event is concurrent (all matchers fire in parallel), not sequential, preventing incorrect assumptions about ordering-dependent hooks like rate limiters gating subsequent hooks (#956)

### Internal/Other Changes

- Bumped `mcp` dependency lower bound to `>=1.23.0` to address GHSA-9h52-p55h-vw2f (CVE-2025-66416), which disables DNS rebinding protection by default in older versions (#927)
- Stabilized eager-flush transcript mirror tests with deterministic wait helpers instead of fixed `asyncio.sleep(0)` yields (#933)
- Updated bundled Claude CLI to version 2.1.142

## 0.1.81

### Internal/Other Changes

- Updated bundled Claude CLI to version 2.1.139

## 0.1.80

### Internal/Other Changes

- Updated bundled Claude CLI to version 2.1.138

## 0.1.79

### Internal/Other Changes

- Updated bundled Claude CLI to version 2.1.137

## 0.1.78

### Internal/Other Changes

- Updated bundled Claude CLI to version 2.1.136

## 0.1.77

### Bug Fixes

- **Actionable error messages after error results**: Replaced the generic `Command failed with exit code 1` exception raised after an error result with one carrying the result's actual error text (e.g. "Reached maximum number of turns"), matching the TypeScript SDK behavior (#918)

### Documentation

- Deprecated `"Skill"` in `allowed_tools` in favor of the `skills` option on `ClaudeAgentOptions`, which provides more granular control over available skills (#924)

### Internal/Other Changes

- Updated bundled Claude CLI to version 2.1.133

## 0.1.76

### New Features

- **API error status on result messages**: Added `api_error_status: int | None` to `ResultMessage`, surfacing the HTTP status code (e.g. 429, 500, 529) from failing API calls. This provides a safe-to-log field for classifying API failures when `is_error=True` (#923)

### Bug Fixes

- **Permission suggestions deserialization**: Fixed `ToolPermissionContext.suggestions` containing raw dicts instead of `PermissionUpdate` instances. Added `PermissionUpdate.from_dict()` so suggestions from `can_use_tool` callbacks can be inspected and echoed back in `PermissionResultAllow(updated_permissions=...)` without `AttributeError` (#920)

### Internal/Other Changes

- Pinned third-party GitHub Actions to immutable commit SHAs (#919)
- Updated bundled Claude CLI to version 2.1.132

## 0.1.75

### Internal/Other Changes

- Updated bundled Claude CLI to version 2.1.131

## 0.1.74

### New Features

- **Hook event streaming**: Added `include_hook_events` option to `ClaudeAgentOptions`. When set, hook events (PreToolUse, PostToolUse, Stop, etc.) are emitted by the CLI and yielded from the message stream as `HookEventMessage`, matching the TypeScript SDK's `includeHookEvents` (#917)
- **Defer hook decision**: Added support for the `"defer"` hook decision in `PreToolUseHookSpecificOutput.permissionDecision` and new `DeferredToolUse` dataclass on `ResultMessage.deferred_tool_use`, bringing parity with the TypeScript SDK's deferred tool use round trip (#865)
- **Strict MCP config**: Added `strict_mcp_config` option to `ClaudeAgentOptions`. When `True`, the CLI only uses MCP servers passed via `mcp_servers`, ignoring project, user, and global MCP configurations for fully deterministic server sets (#915)
- **Permission context enrichment**: Added `decision_reason`, `blocked_path`, `title`, `display_name`, and `description` fields to `ToolPermissionContext`, enabling richer permission prompts in `can_use_tool` callbacks (#909)
- **`updatedToolOutput` for post-tool hooks**: Added `updatedToolOutput` to `PostToolUseHookSpecificOutput` for replacing any tool's output before it reaches the model, not just MCP tools (#911)
- **`xhigh` effort level**: Added `"xhigh"` to the `effort` Literal on `ClaudeAgentOptions` and `AgentDefinition`, an Opus 4.7-specific level that falls back to `high` on other models (#914)
- **Subprocess cleanup on parent exit**: Registered an atexit handler to terminate live CLI subprocesses when the parent process exits, preventing orphaned `claude` processes from leaking (#916)

### Bug Fixes

- **ResourceWarning on disconnect**: Fixed `ResourceWarning: Unclosed <MemoryObjectReceiveStream>` emitted on `ClaudeSDKClient` disconnect and `query()` cleanup by closing the receive stream at the consumer boundary (#908)
- **Session `created_at` timestamp**: Fixed `list_sessions()` returning `created_at=None` for sessions whose first JSONL record lacks a `timestamp` field by scanning the full head buffer instead of only the first line (#907)

### Documentation

- Clarified that `can_use_tool` fires only on `"ask"` permission decisions, not on `"allow"` or `"deny"` (#912)

### Internal/Other Changes

- Updated bundled Claude CLI to version 2.1.129

## 0.1.73

### New Features

- **Eager session store flushing**: Added `session_store_flush` option to `ClaudeAgentOptions` (`"batched"` or `"eager"`). When set to `"eager"`, the transcript mirror delivers frames to `SessionStore.append()` in near-real-time instead of waiting for the end-of-turn flush, enabling live-tailing UIs, cross-process resume, and crash-durability use cases (#905)

### Internal/Other Changes

- Updated bundled Claude CLI to version 2.1.128

## 0.1.72

### Internal/Other Changes

- Updated bundled Claude CLI to version 2.1.126

## 0.1.71

### New Features

- **Domain allowlist fields for sandbox network config**: Added `allowedDomains`, `deniedDomains`, `allowManagedDomainsOnly`, and `allowMachLookup` fields to `SandboxNetworkConfig`, bringing parity with the TypeScript schema and enabling Python SDK users to configure network allowlists with proper type hints (#893)

### Internal/Other Changes

- Updated bundled Claude CLI to version 2.1.123

## 0.1.70

### Bug Fixes

- **In-process MCP tool results silently lost with older `mcp` versions**: Bumped the `mcp` dependency floor to `>=1.19.0`. Older versions mishandled `CallToolResult` returns from SDK MCP tool handlers, causing the model to receive a validation-error blob instead of the actual tool output (#891)
- **Trio nursery corruption on early cancellation**: Fixed `RuntimeError: Nursery stack corrupted` when breaking out of `query()` iteration inside a trio nursery with `options.stderr` set. The stderr reader now uses `spawn_detached()` instead of manually managing a task group, matching the approach already used for the read loop (#885)

### Internal/Other Changes

- Updated bundled Claude CLI to version 2.1.122

## 0.1.69

### Documentation

- Added docstrings to `ClaudeAgentOptions` fields for improved IDE autocompletion and inline documentation (#873)

### Internal/Other Changes

- Updated bundled Claude CLI to version 2.1.121

## 0.1.68

### Internal/Other Changes

- Updated bundled Claude CLI to version 2.1.119

## 0.1.67

### Bug Fixes

- **Trio compatibility restored**: Fixed `RuntimeError: no running event loop` when using `ClaudeSDKClient` or `query()` under trio, a regression introduced in v0.1.51. Uses sniffio-based dispatch to select the correct async primitive (`asyncio.Task` vs `trio.lowlevel.spawn_system_task`) at runtime while preserving the asyncio CPU-spin and cancel-scope fixes from #746 (#870)

### Internal/Other Changes

- Updated bundled Claude CLI to version 2.1.120
- Added `sniffio>=1.0.0` as an explicit runtime dependency (already a transitive dep of anyio)

## 0.1.66

### Internal/Other Changes

- Updated bundled Claude CLI to version 2.1.119

## 0.1.65

### New Features

- **Batch session summaries**: Added `SessionStore.list_session_summaries()` optional protocol method and `fold_session_summary()` helper for O(1)-per-session list views. Stores that maintain append-time summary sidecars can now serve `list_sessions_from_store()` without loading full transcripts, reducing round-trips from N to 1 for N sessions (#847)
- **Import local sessions to store**: Added `import_session_to_store()` for replaying a local on-disk session into any `SessionStore` adapter, enabling migration from local storage to remote stores (#858)
- **Thinking display control**: Added `display` field to `ThinkingConfig` types, forwarded as `--thinking-display` to the CLI. This lets callers override Opus 4.7's default `"omitted"` behavior and receive summarized thinking text (#830)
- **Server tool use and advisor result blocks**: Added `ServerToolUseBlock` and `AdvisorToolResultBlock` content block types, surfacing server-executed tool calls (e.g., `advisor`, `web_search`) and their results that were previously silently dropped (#836)

### Bug Fixes

- **Missing content blocks**: Fixed `server_tool_use` and `advisor_tool_result` content blocks being silently dropped by the message parser, which caused messages carrying only server-side tool calls to arrive as empty `AssistantMessage(content=[])` (#836)

### Documentation

- Fixed misleading `permission_mode` docstrings: `dontAsk` now correctly described as denying unapproved tools (was inverted), and `auto` clarified as using a model classifier (#863)

### Internal/Other Changes

- Dropped `--debug-to-stderr` detection from the transport layer in preparation for CLI flag removal; stderr piping now depends solely on whether a `stderr` callback is registered (#860)
- Added bounded retry on session mirror append and UUID idempotency documentation (#857)
- Updated bundled Claude CLI to version 2.1.118

## 0.1.64

### New Features

- **SessionStore adapter**: Full SessionStore support at parity with the TypeScript SDK. Includes a `SessionStore` protocol with 5 methods (`append`, `load`, `list_sessions`, `delete`, `list_subkeys`), `InMemorySessionStore` reference implementation, transcript mirroring via `--session-mirror`, session resume from store, and 9 new async store-backed helper functions (`list_sessions_from_store`, `get_session_messages_from_store`, `fork_session_via_store`, etc.). Also adds a 13-contract conformance test harness at `claude_agent_sdk.testing.run_session_store_conformance` for third-party adapter authors (#837)
- **Reference SessionStore adapters**: Three copy-in reference `SessionStore` adapters under `examples/session_stores/` — S3 (JSONL part files, mirrors the TS S3 reference), Redis (RPUSH/LRANGE lists + zset index), and Postgres (`asyncpg` + jsonb rows). Not shipped in the wheel; users copy the file they need into their project (#842)

### Internal/Other Changes

- Updated bundled Claude CLI to version 2.1.116

## 0.1.63

### Internal/Other Changes

- Updated bundled Claude CLI to version 2.1.114

## 0.1.62

### New Features

- **Top-level `skills` option**: Added `skills` parameter to `ClaudeAgentOptions` for enabling skills on the main session without manually configuring `allowed_tools` and `setting_sources`. Supports `"all"` for every discovered skill, a list of named skills, or `[]` to suppress all skills (#804)

### Internal/Other Changes

- Updated bundled Claude CLI to version 2.1.113

## 0.1.61

### Internal/Other Changes

- Updated bundled Claude CLI to version 2.1.112

## 0.1.60

### New Features

- **Subagent transcript helpers**: Added `list_subagents()` and `get_subagent_messages()` session helpers for reading subagent transcripts, enabling inspection of subagent message chains spawned during a session (#825)
- **Distributed tracing**: Propagate W3C trace context (`TRACEPARENT`/`TRACESTATE`) to the CLI subprocess when an OpenTelemetry span is active, connecting SDK and CLI traces end-to-end. Install with `pip install claude-agent-sdk[otel]` for optional OpenTelemetry support (#821)
- **Cascading session deletion**: `delete_session()` now removes the sibling subagent transcript directory alongside the session file, matching TypeScript SDK behavior (#805)

### Bug Fixes

- **Empty setting sources**: Fixed `setting_sources=[]` being silently dropped (treated as falsy), which caused the CLI to load default settings instead of disabling all filesystem settings. An empty list now correctly passes `--setting-sources=` to disable all sources (#822)

### Internal/Other Changes

- Updated bundled Claude CLI to version 2.1.111

## 0.1.59

### Internal/Other Changes

- Updated bundled Claude CLI to version 2.1.105

## 0.1.58

### Internal/Other Changes

- Updated bundled Claude CLI to version 2.1.97

## 0.1.57

### New Features

- **Cross-user prompt caching**: Added `exclude_dynamic_sections` option to `SystemPromptPreset`, enabling cross-user prompt cache hits by moving per-user dynamic sections (working directory, memory, git status) out of the system prompt (#797)
- **Auto permission mode**: Added `"auto"` to the `PermissionMode` type, bringing parity with the TypeScript SDK and CLI v2.1.90+ (#785)

### Bug Fixes

- **Thinking configuration**: Fixed `thinking={"type": "adaptive"}` incorrectly mapping to `--max-thinking-tokens 32000` instead of `--thinking adaptive`. The `disabled` type similarly now uses `--thinking disabled` instead of `--max-thinking-tokens 0`, matching the TypeScript SDK behavior (#796)

### Internal/Other Changes

- Updated bundled Claude CLI to version 2.1.96

## 0.1.56

### Internal/Other Changes

- Updated bundled Claude CLI to version 2.1.92

## 0.1.55

### Bug Fixes

- **MCP large tool results**: Forward `maxResultSizeChars` from `ToolAnnotations` via `_meta` to bypass Zod annotation stripping in the CLI, fixing silent truncation of large MCP tool results (>50K chars) (#756)

### Internal/Other Changes

- Updated bundled Claude CLI to version 2.1.91

## 0.1.53

### Bug Fixes

- **Setting sources flag**: Fixed `--setting-sources` being passed as an empty string when not provided, which caused the CLI to misparse subsequent flags (#778)
- **String prompt deadlock**: Fixed deadlock when using `query()` with a string prompt and hooks/MCP servers that trigger many tool calls, by spawning `wait_for_result_and_end_input()` as a background task (#780)

### Internal/Other Changes

- Updated bundled Claude CLI to version 2.1.88

## 0.1.52

### New Features

- **Context usage**: Added `get_context_usage()` method to `ClaudeSDKClient` for querying context window usage by category (#764)
- **Annotated parameter descriptions**: The `@tool` decorator and `create_sdk_mcp_server` now support `typing.Annotated` for per-parameter descriptions in JSON Schema (#762)
- **ToolPermissionContext fields**: Exposed `tool_use_id` and `agent_id` in `ToolPermissionContext` for distinguishing parallel permission requests (#754)
- **Session ID option**: Added `session_id` option to `ClaudeAgentOptions` for specifying custom session IDs (#750)

### Bug Fixes

- **String prompt in connect()**: Fixed `connect(prompt="...")` silently dropping the string prompt, causing `receive_messages()` to hang indefinitely (#769)
- **Cancel request handling**: Implemented `control_cancel_request` handling so in-flight hook callbacks are properly cancelled when the CLI abandons them (#751)

### Internal/Other Changes

- Updated bundled Claude CLI to version 2.1.87
- Increased CI timeout for example tests and reduced sleep duration in error handling example (#760)

## 0.1.51

### New Features

- **Session management**: Added `fork_session()`, `delete_session()`, and offset-based pagination for session listing (#744)
- **Task budget**: Added `task_budget` option for token budget management (#747)
- **SystemPromptFile**: Added support for `--system-prompt-file` CLI flag via `SystemPromptFile` (#591)
- **AgentDefinition fields**: Added `disallowedTools`, `maxTurns`, and `initialPrompt` to `AgentDefinition` (#759)
- **Preserved fields**: Preserve dropped fields on `AssistantMessage` and `ResultMessage` for forward compatibility (#718)

### Bug Fixes

- **Python 3.10 compatibility**: Use `typing_extensions.TypedDict` on Python 3.10 for `NotRequired` support (#761)
- **ResultMessage errors field**: Added missing `errors` field to `ResultMessage` (#749)
- **Async generator cleanup**: Resolved cross-task cancel scope `RuntimeError` on async generator cleanup (#746)
- **MCP tool input_schema**: Convert `TypedDict` input_schema to proper JSON Schema in SDK MCP tools (#736)
- **initialize_timeout**: Pass `initialize_timeout` from env var in `query()` (#743)
- **Async event loop blocking**: Defer CLI discovery to `connect()` to avoid blocking async event loops (#722)
- **Permission mode**: Added missing `dontAsk` permission mode to types (#719)
- **Environment filtering**: Filter `CLAUDECODE` env var from subprocess environment (#732)
- **Process cleanup**: Added `SIGKILL` fallback when `SIGTERM` handler blocks in `close()` (#729)
- **Duplicate warning**: Removed duplicate version warning and included CLI path (#720)
- **MCP resource types**: Handle `resource_link` and embedded resource content types in SDK MCP tools (#725)
- **Stdin timeout**: Removed stdin timeout for hooks and SDK MCP servers (#731)
- **Stdout parsing**: Skip non-JSON lines on CLI stdout to prevent buffer corruption (#723)
- **MCP error propagation**: Propagate `is_error` flag from SDK MCP tool results (#717)
- **Install script**: Retry `install.sh` fetch on 429 with pipefail + jitter (#708)

### Internal/Other Changes

- Updated bundled Claude CLI to version 2.1.85

## 0.1.50

### New Features

- **Session info**: Added `tag` and `created_at` fields to `SDKSessionInfo` and new `get_session_info()` function for retrieving session metadata (#667)

### Internal/Other Changes

- Updated bundled Claude CLI to version 2.1.81
- Hardened PyPI publish workflow against partial-upload failures (#700)
- Added daily PyPI storage quota monitoring (#705)

## 0.1.49

### New Features

- **AgentDefinition**: Added `skills`, `memory`, and `mcpServers` fields (#684)
- **AssistantMessage usage**: Preserve per-turn `usage` on `AssistantMessage` (#685)
- **Session tagging**: Added `tag_session()` with Unicode sanitization (#670)
- **Session renaming**: Added `rename_session()` (#668)
- **RateLimitEvent**: Added typed `RateLimitEvent` message (#648)

### Bug Fixes

- **CLAUDE_CODE_ENTRYPOINT**: Use default-if-absent semantics to match TS SDK (#686)
- **Fine-grained tool streaming**: Reverted the env-var workaround from 0.1.48; partial-message delivery is now handled upstream (#671)

### Internal/Other Changes

- Updated bundled Claude CLI to version 2.1.77
- Added macOS x86_64 wheel to the published matrix (#661)
- Upload wheel-check artifacts in CI (#662)
- Docs: clarified `allowed_tools` as a permission allowlist (#649)

## 0.1.48

### Bug Fixes

- **Fine-grained tool streaming**: Fixed `include_partial_messages=True` not delivering `input_json_delta` events by enabling the `CLAUDE_CODE_ENABLE_FINE_GRAINED_TOOL_STREAMING` environment variable in the subprocess. This regression affected versions 0.1.36 through 0.1.47 for users without the server-side feature flag (#644)

### Internal/Other Changes

- Updated bundled Claude CLI to version 2.1.71

## 0.1.47

### Internal/Other Changes

- Updated bundled Claude CLI to version 2.1.70

## 0.1.46

### New Features

- **Session history functions**: Added `list_sessions()` and `get_session_messages()` top-level functions for retrieving past session data (#622)
- **MCP control methods**: Added `add_mcp_server()`, `remove_mcp_server()`, and typed `McpServerStatus` for runtime MCP server management (#620)
- **Typed task messages**: Added `TaskStarted`, `TaskProgress`, and `TaskNotification` message subclasses for better type safety when handling task-related events (#621)
- **ResultMessage stop_reason**: Added `stop_reason` field to `ResultMessage` for inspecting why a conversation turn ended (#619)
- **Hook input enhancements**: Added `agent_id` and `agent_type` fields to tool-lifecycle hook inputs (`PreToolUseHookInput`, `PostToolUseHookInput`, `PostToolUseFailureHookInput`) (#628)

### Bug Fixes

- **String prompt MCP initialization**: Fixed an issue where passing a string prompt would close stdin before MCP server initialization completed, causing MCP servers to fail to register (#630)

### Internal/Other Changes

- Updated bundled Claude CLI to version 2.1.69

## 0.1.45

### Internal/Other Changes

- Updated bundled Claude CLI to version 2.1.63

## 0.1.44

### Internal/Other Changes

- Updated bundled Claude CLI to version 2.1.59

## 0.1.43

### Internal/Other Changes

- Updated bundled Claude CLI to version 2.1.56

## 0.1.42

### Internal/Other Changes

- Updated bundled Claude CLI to version 2.1.55

## 0.1.41

### Internal/Other Changes

- Updated bundled Claude CLI to version 2.1.52

## 0.1.40

### Bug Fixes

- **Unknown message type handling**: Fixed an issue where unrecognized CLI message types (e.g., `rate_limit_event`) would crash the session by raising `MessageParseError`. Unknown message types are now silently skipped, making the SDK forward-compatible with future CLI message types (#598)

### Internal/Other Changes

- Updated bundled Claude CLI to version 2.1.51

## 0.1.39

### Internal/Other Changes

- Updated bundled Claude CLI to version 2.1.49

## 0.1.38

### Internal/Other Changes

- Updated bundled Claude CLI to version 2.1.47

## 0.1.37

### Internal/Other Changes

- Updated bundled Claude CLI to version 2.1.44

## 0.1.36

### New Features

- **Thinking configuration**: Added `ThinkingConfig` types (`ThinkingConfigAdaptive`, `ThinkingConfigEnabled`, `ThinkingConfigDisabled`) and `thinking` field to `ClaudeAgentOptions` for fine-grained control over extended thinking behavior. The new `thinking` field takes precedence over the now-deprecated `max_thinking_tokens` field (#565)
- **Effort option**: Added `effort` field to `ClaudeAgentOptions` supporting `"low"`, `"medium"`, `"high"`, and `"max"` values for controlling thinking depth (#565)

### Internal/Other Changes

- Updated bundled Claude CLI to version 2.1.42

## 0.1.35

### Internal/Other Changes

- Updated bundled Claude CLI to version 2.1.39

## 0.1.34

### Internal/Other Changes

- Updated bundled Claude CLI to version 2.1.38
- Updated CI workflows to use Claude Opus 4.6 model (#556)

## 0.1.33

### Internal/Other Changes

- Updated bundled Claude CLI to version 2.1.37

## 0.1.32

### Internal/Other Changes

- Updated bundled Claude CLI to version 2.1.36

## 0.1.31

### New Features

- **MCP tool annotations support**: Added support for MCP tool annotations via the `@tool` decorator's new `annotations` parameter, allowing developers to specify metadata hints like `readOnlyHint`, `destructiveHint`, `idempotentHint`, and `openWorldHint`. Re-exported `ToolAnnotations` from `claude_agent_sdk` for convenience (#551)

### Bug Fixes

- **Large agent definitions**: Fixed an issue where large agent definitions would silently fail to register due to platform-specific CLI argument size limits (ARG_MAX). Agent definitions are now sent via the initialize control request through stdin, matching the TypeScript SDK approach and allowing arbitrarily large agent payloads (#468)

### Internal/Other Changes

- Updated bundled Claude CLI to version 2.1.33

## 0.1.30

### Internal/Other Changes

- Updated bundled Claude CLI to version 2.1.32

## 0.1.29

### New Features

- **New hook events**: Added support for three new hook event types (#545):
  - `Notification` — for handling notification events with `NotificationHookInput` and `NotificationHookSpecificOutput`
  - `SubagentStart` — for handling subagent startup with `SubagentStartHookInput` and `SubagentStartHookSpecificOutput`
  - `PermissionRequest` — for handling permission requests with `PermissionRequestHookInput` and `PermissionRequestHookSpecificOutput`

- **Enhanced hook input/output types**: Added missing fields to existing hook types (#545):
  - `PreToolUseHookInput`: added `tool_use_id`
  - `PostToolUseHookInput`: added `tool_use_id`
  - `SubagentStopHookInput`: added `agent_id`, `agent_transcript_path`, `agent_type`
  - `PreToolUseHookSpecificOutput`: added `additionalContext`
  - `PostToolUseHookSpecificOutput`: added `updatedMCPToolOutput`

### Internal/Other Changes

- Updated bundled Claude CLI to version 2.1.31

## 0.1.28

### Bug Fixes

- **AssistantMessage error field**: Fixed `AssistantMessage.error` field not being populated due to incorrect data path. The error field is now correctly read from the top level of the response (#506)

### Internal/Other Changes

- Updated bundled Claude CLI to version 2.1.30

## 0.1.27

### Internal/Other Changes

- Updated bundled Claude CLI to version 2.1.29

## 0.1.26

### New Features

- **PostToolUseFailure hook event**: Added `PostToolUseFailure` hook event type for handling tool use failures, including `PostToolUseFailureHookInput` and `PostToolUseFailureHookSpecificOutput` types (#535)

### Internal/Other Changes

- Updated bundled Claude CLI to version 2.1.27

## 0.1.25

### Internal/Other Changes

- Updated bundled Claude CLI to version 2.1.23

## 0.1.24

### Internal/Other Changes

- Updated bundled Claude CLI to version 2.1.22

## 0.1.23

### Features

- **MCP status querying**: Added public `get_mcp_status()` method to `ClaudeSDKClient` for querying MCP server connection status without accessing private internals (#516)

### Internal/Other Changes

- Updated bundled Claude CLI to version 2.1.20

## 0.1.22

### Features

- Added `tool_use_result` field to `UserMessage` (#495)

### Bug Fixes

- Added permissions to release job in auto-release workflow (#504)

### Internal/Other Changes

- Updated bundled Claude CLI to version 2.1.19
- Extracted build-and-publish workflow into reusable component (#488)

## 0.1.21

### Internal/Other Changes

- Updated bundled Claude CLI to version 2.1.15

## 0.1.20

### Bug Fixes

- **Permission callback test reliability**: Improved robustness of permission callback end-to-end tests (#485)

### Documentation

- Updated Claude Agent SDK documentation link (#442)

### Internal/Other Changes

- Updated bundled Claude CLI to version 2.1.9
- **CI improvements**: Updated claude-code actions from @beta to @v1 (#467)

## 0.1.19

### Internal/Other Changes

- Updated bundled Claude CLI to version 2.1.1
- **CI improvements**: Jobs requiring secrets now skip when running from forks (#451)
- Fixed YAML syntax error in create-release-tag workflow (#429)

## 0.1.18

### Internal/Other Changes

- **Docker-based test infrastructure**: Added Docker support for running e2e tests in containerized environments, helping catch Docker-specific issues (#424)
- Updated bundled Claude CLI to version 2.0.72

## 0.1.17

### New Features

- **UserMessage UUID field**: Added `uuid` field to `UserMessage` response type, making it easier to use the `rewind_files()` method by providing direct access to message identifiers needed for file checkpointing (#418)

### Internal/Other Changes

- Updated bundled Claude CLI to version 2.0.70

## 0.1.16

### Bug Fixes

- **Rate limit detection**: Fixed parsing of the `error` field in `AssistantMessage`, enabling applications to detect and handle API errors like rate limits. Previously, the `error` field was defined but never populated from CLI responses (#405)

### Internal/Other Changes

- Updated bundled Claude CLI to version 2.0.68

## 0.1.15

### New Features

- **File checkpointing and rewind**: Added `enable_file_checkpointing` option to `ClaudeAgentOptions` and `rewind_files(user_message_id)` method to `ClaudeSDKClient` and `Query`. This enables reverting file changes made during a session back to a specific checkpoint, useful for exploring different approaches or recovering from unwanted modifications (#395)

### Documentation

- Added license and terms section to README (#399)

## 0.1.14

### Internal/Other Changes

- Updated bundled Claude CLI to version 2.0.62

## 0.1.13

### Bug Fixes

- **Faster error handling**: CLI errors (e.g., invalid session ID) now propagate to pending requests immediately instead of waiting for the 60-second timeout (#388)
- **Pydantic 2.12+ compatibility**: Fixed `PydanticUserError` caused by `McpServer` type only being imported under `TYPE_CHECKING` (#385)
- **Concurrent subagent writes**: Added write lock to prevent `BusyResourceError` when multiple subagents invoke MCP tools in parallel (#391)

### Internal/Other Changes

- Updated bundled Claude CLI to version 2.0.59

## 0.1.12

### New Features

- **Tools option**: Added `tools` option to `ClaudeAgentOptions` for controlling the base set of available tools, matching the TypeScript SDK functionality. Supports three modes:
  - Array of tool names to specify which tools should be available (e.g., `["Read", "Edit", "Bash"]`)
  - Empty array `[]` to disable all built-in tools
  - Preset object `{"type": "preset", "preset": "claude_code"}` to use the default Claude Code toolset
- **SDK beta support**: Added `betas` option to `ClaudeAgentOptions` for enabling Anthropic API beta features. Currently supports `"context-1m-2025-08-07"` for extended context window

## 0.1.11

### Internal/Other Changes

- Updated bundled Claude CLI to version 2.0.57

## 0.1.10

### Internal/Other Changes

- Updated bundled Claude CLI to version 2.0.53

## 0.1.9

### Internal/Other Changes

- Updated bundled Claude CLI to version 2.0.49

## 0.1.8

### Features

- Claude Code is now included by default in the package, removing the requirement to install it separately. If you do wish to use a separately installed build, use the `cli_path` field in `Options`.

## 0.1.7

### Features

- **Structured outputs support**: Agents can now return validated JSON matching your schema. See https://docs.claude.com/en/docs/agent-sdk/structured-outputs. (#340)
- **Fallback model handling**: Added automatic fallback model handling for improved reliability and parity with the TypeScript SDK. When the primary model is unavailable, the SDK will automatically use a fallback model (#317)
- **Local Claude CLI support**: Added support for using a locally installed Claude CLI from `~/.claude/local/claude`, enabling development and testing with custom Claude CLI builds (#302)

## 0.1.6

### Features

- **Max budget control**: Added `max_budget_usd` option to set a maximum spending limit in USD for SDK sessions. When the budget is exceeded, the session will automatically terminate, helping prevent unexpected costs (#293)
- **Extended thinking configuration**: Added `max_thinking_tokens` option to control the maximum number of tokens allocated for Claude's internal reasoning process. This allows fine-tuning of the balance between response quality and token usage (#298)

### Bug Fixes

- **System prompt defaults**: Fixed issue where a default system prompt was being used when none was specified. The SDK now correctly uses an empty system prompt by default, giving users full control over agent behavior (#290)

## 0.1.5

### Features

- **Plugin support**: Added the ability to load Claude Code plugins programmatically through the SDK. Plugins can be specified using the new `plugins` field in `ClaudeAgentOptions` with a `SdkPluginConfig` type that supports loading local plugins by path. This enables SDK applications to extend functionality with custom commands and capabilities defined in plugin directories

## 0.1.4

### Features

- **Skip version check**: Added `CLAUDE_AGENT_SDK_SKIP_VERSION_CHECK` environment variable to allow users to disable the Claude Code version check. Set this environment variable to skip the minimum version validation when the SDK connects to Claude Code. (Only recommended if you already have Claude Code 2.0.0 or higher installed, otherwise some functionality may break)
- SDK MCP server tool calls can now return image content blocks

## 0.1.3

### Features

- **Strongly-typed hook inputs**: Added typed hook input structures (`PreToolUseHookInput`, `PostToolUseHookInput`, `UserPromptSubmitHookInput`, etc.) using TypedDict for better IDE autocomplete and type safety. Hook callbacks now receive fully typed input parameters

### Bug Fixes

- **Hook output field conversion**: Fixed bug where Python-safe field names (`async_`, `continue_`) in hook outputs were not being converted to CLI format (`async`, `continue`). This caused hook control fields to be silently ignored, preventing proper hook behavior. The SDK now automatically converts field names when communicating with the CLI

### Internal/Other Changes

- **CI/CD**: Re-enabled Windows testing in the end-to-end test workflow. Windows CI had been temporarily disabled but is now fully operational across all test suites

## 0.1.2

### Bug Fixes

- **Hook output fields**: Added missing hook output fields to match the TypeScript SDK, including `reason`, `continue_`, `suppressOutput`, and `stopReason`. The `decision` field now properly supports both "approve" and "block" values. Added `AsyncHookJSONOutput` type for deferred hook execution and proper typing for `hookSpecificOutput` with discriminated unions

## 0.1.1

### Features

- **Minimum Claude Code version check**: Added version validation to ensure Claude Code 2.0.0+ is installed. The SDK will display a warning if an older version is detected, helping prevent compatibility issues
- **Updated PermissionResult types**: Aligned permission result types with the latest control protocol for better type safety and compatibility

### Improvements

- **Model references**: Updated all examples and tests to use the simplified `claude-sonnet-4-5` model identifier instead of dated version strings

## 0.1.0

Introducing the Claude Agent SDK! The Claude Code SDK has been renamed to better reflect its capabilities for building AI agents across all domains, not just coding.

### Breaking Changes

#### Type Name Changes

- **ClaudeCodeOptions renamed to ClaudeAgentOptions**: The options type has been renamed to match the new SDK branding. Update all imports and type references:

  ```python
  # Before
  from claude_agent_sdk import query, ClaudeCodeOptions
  options = ClaudeCodeOptions(...)

  # After
  from claude_agent_sdk import query, ClaudeAgentOptions
  options = ClaudeAgentOptions(...)
  ```

#### System Prompt Changes

- **Merged prompt options**: The `custom_system_prompt` and `append_system_prompt` fields have been merged into a single `system_prompt` field for simpler configuration
- **No default system prompt**: The Claude Code system prompt is no longer included by default, giving you full control over agent behavior. To use the Claude Code system prompt, explicitly set:
  ```python
  system_prompt={"type": "preset", "preset": "claude_code"}
  ```

#### Settings Isolation

- **No filesystem settings by default** (until 0.1.53): Settings files (`settings.json`, `CLAUDE.md`), slash commands, and subagents are no longer loaded automatically. Since 0.1.53, filesystem settings load unless you opt out; use `setting_sources=[]` (0.1.60 or later)
- **Explicit settings control**: Use the new `setting_sources` field to specify which settings locations to load: `["user", "project", "local"]`

For full migration instructions, see our [migration guide](https://docs.claude.com/en/docs/claude-code/sdk/migration-guide).

### New Features

- **Programmatic subagents**: Subagents can now be defined inline in code using the `agents` option, enabling dynamic agent creation without filesystem dependencies. [Learn more](https://docs.claude.com/en/api/agent-sdk/subagents)
- **Session forking**: Resume sessions with the new `fork_session` option to branch conversations and explore different approaches from the same starting point. [Learn more](https://docs.claude.com/en/api/agent-sdk/sessions)
- **Granular settings control**: The `setting_sources` option gives you fine-grained control over which filesystem settings to load, improving isolation for CI/CD, testing, and production deployments

### Documentation

- Comprehensive documentation now available in the [API Guide](https://docs.claude.com/en/api/agent-sdk/overview)
- New guides for [Custom Tools](https://docs.claude.com/en/api/agent-sdk/custom-tools), [Permissions](https://docs.claude.com/en/api/agent-sdk/permissions), [Session Management](https://docs.claude.com/en/api/agent-sdk/sessions), and more
- Complete [Python API reference](https://docs.claude.com/en/api/agent-sdk/python)

## 0.0.22

- Introduce custom tools, implemented as in-process MCP servers.
- Introduce hooks.
- Update internal `Transport` class to lower-level interface.
- `ClaudeSDKClient` can no longer be run in different async contexts.

## 0.0.19

- Add `ClaudeCodeOptions.add_dirs` for `--add-dir`
- Fix ClaudeCodeSDK hanging when MCP servers log to Claude Code stderr

## 0.0.18

- Add `ClaudeCodeOptions.settings` for `--settings`

## 0.0.17

- Remove dependency on asyncio for Trio compatibility

## 0.0.16

- Introduce ClaudeSDKClient for bidirectional streaming conversation
- Support Message input, not just string prompts, in query()
- Raise explicit error if the cwd does not exist

## 0.0.14

- Add safety limits to Claude Code CLI stderr reading
- Improve handling of output JSON messages split across multiple stream reads

## 0.0.13

- Update MCP (Model Context Protocol) types to align with Claude Code expectations
- Fix multi-line buffering issue
- Rename cost_usd to total_cost_usd in API responses
- Fix optional cost fields handling
