# Workflow

```bash
# Lint and style
# Check for issues and fix automatically
python -m ruff check src/ tests/ scripts/ --fix
python -m ruff format src/ tests/ scripts/

# Typecheck
python -m mypy src/ scripts/

# Run all tests
python -m pytest tests/

# Run specific test file
python -m pytest tests/test_client.py
```

# Codebase Structure

- `src/claude_agent_sdk/` - Main package
  - `client.py` - ClaudeSDKClient for interactive sessions
  - `query.py` - One-shot query function
  - `types.py` - Type definitions
  - `_internal/` - Internal implementation details
    - `transport/subprocess_cli.py` - CLI subprocess management
    - `message_parser.py` - Message parsing logic

# Security hardening for GitHub Actions

Workflow jobs in this repository that call Claude run with three protections.
Keep them when you add or edit a workflow.

1. **Egress-firewall runner.** The job has `runs-on: ubuntu-24.04-firewall`,
   a GitHub-hosted runner that filters the job's outbound network traffic. Do
   not move a job that calls Claude to another runner.
2. **Network allow list.** `.github/egress-firewall.yaml` lists the hosts
   those jobs may reach, besides any that GitHub's firewall allows by default.
   Keep `mode: enforce`, which is what makes the firewall block the rest. Follow
   that file's header when you add a host.
3. **Auto permission mode.** Every step that runs the Claude Code action
   (`uses: anthropics/claude-code-action`, or a local action with a
   `claude_args` input) passes `--permission-mode auto` in `claude_args`. A tool
   call that needs permission and that the allowed tools do not cover then runs
   only if Claude Code's safety review passes it. Allow only the tools the job
   needs, and keep any `--disallowedTools` list a step has. Use `claude-opus-4-6`
   or a newer model: on an older one Claude Code falls back to its default
   permission mode.

`build-and-publish.yml`'s `publish` and `release` jobs hold the publishing
credentials (PyPI upload rights and the deploy key) and do not call Claude.
PyPI upload rights come from trusted publishing, which PyPI grants only to jobs
in the `production` environment, so keep jobs that call Claude out of that
environment. Claude writes the changelog in `generate-changelog.yml`, a job with
none of those credentials that runs after the upload to PyPI, and the `release`
job takes only `CHANGELOG.md` from it. Both jobs refuse that file unless it is a
plain text file with no credential-like strings in it. Keep it that way.

Exception (listed with its reason in an exemption table in
`.github/scripts/check_workflow_hardening.py`): `test.yml`'s `test-e2e` job runs
on Linux, macOS and Windows. Its matrix uses `ubuntu-24.04-firewall` for Linux.
GitHub offers no such runner for macOS or Windows, so there the tests run
through `.github/scripts/run-e2e-firewalled-macos.sh` and
`.github/scripts/run-e2e-firewalled-windows.ps1`: as a separate
non-administrator user whose outbound traffic the OS firewall limits to the
Claude API. Keep running them that way. The check makes sure the matrix's only
Linux entry is `ubuntu-24.04-firewall`, but it does not look at those steps:
keep the two scripts by hand.

`.github/workflows/workflow-hardening.yml` fails when a job that runs the Claude
Code action or mentions `ANTHROPIC_FEDERATION_RULE_ID` breaks protection 1 or 3,
or when the allow list is missing, empty, not `mode: enforce`, or names a host
with `*`. It cannot see a job that calls Claude another way, so check new
workflows by hand too. If a job cannot meet protection 1 or 3, add it with the
reason to the matching exemption table in
`.github/scripts/check_workflow_hardening.py`. A job in `EXEMPT_FROM_AUTO_MODE`
must set no permission mode at all. Do not skip or weaken the check.

Keep each workflow's `permissions:` block minimal, and never print tokens or
environment variables in workflow logs.
