# Claude Agent SDK for Python

Python SDK for Claude Agent. See the [Claude Agent SDK documentation](https://platform.claude.com/docs/en/agent-sdk/python) for more information.

## Installation

```bash
pip install claude-agent-sdk
```

**Prerequisites:**

- Python 3.10+

**Note:** The Claude Code CLI is automatically bundled with the package - no separate installation required! The SDK will use the bundled CLI by default. If you prefer to use a system-wide installation or a specific version, you can:

- Install Claude Code separately: `curl -fsSL https://claude.ai/install.sh | bash`
- Specify a custom path: `ClaudeAgentOptions(cli_path="/path/to/claude")`

## Quick Start

```python
import anyio
from claude_agent_sdk import query

async def main():
    async for message in query(prompt="What is 2 + 2?"):
        print(message)

anyio.run(main)
```

## Basic Usage: query()

`query()` is an async function for querying Claude Code. It returns an `AsyncIterator` of response messages. See [src/claude_agent_sdk/query.py](src/claude_agent_sdk/query.py).

```python
from claude_agent_sdk import query, ClaudeAgentOptions, AssistantMessage, TextBlock

# Simple query
async for message in query(prompt="Hello Claude"):
    if isinstance(message, AssistantMessage):
        for block in message.content:
            if isinstance(block, TextBlock):
                print(block.text)

# With options
options = ClaudeAgentOptions(
    system_prompt="You are a helpful assistant",
    max_turns=1
)

async for message in query(prompt="Tell me a joke", options=options):
    print(message)
```

### Using Tools

By default, Claude has access to the full [Claude Code toolset](https://code.claude.com/docs/en/settings#tools-available-to-claude) (Read, Write, Edit, Bash, and others). `allowed_tools` is a permission allowlist: listed tools are auto-approved, and unlisted tools fall through to `permission_mode` and `can_use_tool` for a decision. It does not remove tools from Claude's toolset. To block specific tools, use `disallowed_tools`. See the [permissions guide](https://platform.claude.com/docs/en/agent-sdk/permissions) for the full evaluation order.

```python
options = ClaudeAgentOptions(
    allowed_tools=["Read", "Write", "Bash"],  # auto-approve these tools
    permission_mode='acceptEdits'  # auto-accept file edits
)

async for message in query(
    prompt="Create a hello.py file",
    options=options
):
    # Process tool use and results
    pass
```

### Working Directory

```python
from pathlib import Path

options = ClaudeAgentOptions(
    cwd="/path/to/project"  # or Path("/path/to/project")
)
```

### System Prompt

By default, Claude Code builds the system prompt on a session's first request, records it, and reuses it on every later request, including after you resume the session. A changed custom prompt, or changed `append` text on the `claude_code` preset, then has no effect until the session is compacted or you start a new session. To rebuild the prompt on every request instead, for example while you iterate on its wording, set `snapshot` to `False` in the `{"type": "preset", ...}` or `{"type": "custom", ...}` dict:

```python
options = ClaudeAgentOptions(
    system_prompt={"type": "custom", "prompt": "You are a release bot.", "snapshot": False}
)
```

Requires Claude Code CLI 2.1.257 or later. Before 2.1.265, a session with an `append` or custom prompt recorded it only when `snapshot` was True. See [Modifying system prompts](https://code.claude.com/docs/en/agent-sdk/modifying-system-prompts#change-the-prompt-of-an-existing-session) for details.

## ClaudeSDKClient

`ClaudeSDKClient` supports bidirectional, interactive conversations with Claude
Code. See [src/claude_agent_sdk/client.py](src/claude_agent_sdk/client.py).

Unlike `query()`, `ClaudeSDKClient` additionally enables **custom tools** and **hooks**, both of which can be defined as Python functions.

### Custom Tools (as In-Process SDK MCP Servers)

A **custom tool** is a Python function that you can offer to Claude, for Claude to invoke as needed.

Custom tools are implemented in-process MCP servers that run directly within your Python application, eliminating the need for separate processes that regular MCP servers require.

For an end-to-end example, see [MCP Calculator](examples/mcp_calculator.py).

#### Creating a Simple Tool

```python
from claude_agent_sdk import tool, create_sdk_mcp_server, ClaudeAgentOptions, ClaudeSDKClient

# Define a tool using the @tool decorator
@tool("greet", "Greet a user", {"name": str})
async def greet_user(args):
    return {
        "content": [
            {"type": "text", "text": f"Hello, {args['name']}!"}
        ]
    }

# Create an SDK MCP server
server = create_sdk_mcp_server(
    name="my-tools",
    version="1.0.0",
    tools=[greet_user]
)

# Use it with Claude. allowed_tools pre-approves the tool so it runs
# without a permission prompt; it does not control tool availability.
options = ClaudeAgentOptions(
    mcp_servers={"tools": server},
    allowed_tools=["mcp__tools__greet"]
)

async with ClaudeSDKClient(options=options) as client:
    await client.query("Greet Alice")

    # Extract and print response
    async for msg in client.receive_response():
        print(msg)
```

#### Benefits Over External MCP Servers

- **No subprocess management** - Runs in the same process as your application
- **Better performance** - No IPC overhead for tool calls
- **Simpler deployment** - Single Python process instead of multiple
- **Easier debugging** - All code runs in the same process
- **Type safety** - Direct Python function calls with type hints

#### Migration from External Servers

```python
# BEFORE: External MCP server (separate process)
options = ClaudeAgentOptions(
    mcp_servers={
        "calculator": {
            "type": "stdio",
            "command": "python",
            "args": ["-m", "calculator_server"]
        }
    }
)

# AFTER: SDK MCP server (in-process)
from my_tools import add, subtract  # Your tool functions

calculator = create_sdk_mcp_server(
    name="calculator",
    tools=[add, subtract]
)

options = ClaudeAgentOptions(
    mcp_servers={"calculator": calculator}
)
```

#### Mixed Server Support

You can use both SDK and external MCP servers together:

```python
options = ClaudeAgentOptions(
    mcp_servers={
        "internal": sdk_server,      # In-process SDK server
        "external": {                # External subprocess server
            "type": "stdio",
            "command": "external-server"
        }
    }
)
```

### Hooks

A **hook** is a Python function that the Claude Code _application_ (_not_ Claude) invokes at specific points of the Claude agent loop. Hooks can provide deterministic processing and automated feedback for Claude. Read more in [Intercept and control agent behavior with hooks](https://platform.claude.com/docs/en/agent-sdk/hooks).

For more examples, see examples/hooks.py.

#### Example

```python
from claude_agent_sdk import ClaudeAgentOptions, ClaudeSDKClient, HookMatcher

async def check_bash_command(input_data, tool_use_id, context):
    tool_name = input_data["tool_name"]
    tool_input = input_data["tool_input"]
    if tool_name != "Bash":
        return {}
    command = tool_input.get("command", "")
    block_patterns = ["foo.sh"]
    for pattern in block_patterns:
        if pattern in command:
            return {
                "hookSpecificOutput": {
                    "hookEventName": "PreToolUse",
                    "permissionDecision": "deny",
                    "permissionDecisionReason": f"Command contains invalid pattern: {pattern}",
                }
            }
    return {}

options = ClaudeAgentOptions(
    allowed_tools=["Bash"],
    hooks={
        "PreToolUse": [
            HookMatcher(matcher="Bash", hooks=[check_bash_command]),
        ],
    }
)

async with ClaudeSDKClient(options=options) as client:
    # Test 1: Command with forbidden pattern (will be blocked)
    await client.query("Run the bash command: ./foo.sh --help")
    async for msg in client.receive_response():
        print(msg)

    print("\n" + "=" * 50 + "\n")

    # Test 2: Safe command that should work
    await client.query("Run the bash command: echo 'Hello from hooks example!'")
    async for msg in client.receive_response():
        print(msg)
```

## Types

See [src/claude_agent_sdk/types.py](src/claude_agent_sdk/types.py) for complete type definitions:

- `ClaudeAgentOptions` - Configuration options
- `AssistantMessage`, `UserMessage`, `SystemMessage`, `ResultMessage` - Message types
- `TextBlock`, `ToolUseBlock`, `ToolResultBlock` - Content blocks

## Error Handling

```python
from claude_agent_sdk import (
    ClaudeSDKError,      # Base error
    CLINotFoundError,    # Claude Code not installed
    CLIConnectionError,  # Connection issues
    ProcessError,        # Process failed
    ResultError,         # Run ended with an error result (subclass of ProcessError)
    CLIJSONDecodeError,  # JSON parsing issues
)

try:
    async for message in query(prompt="Hello"):
        pass
except CLINotFoundError:
    print("Please install Claude Code")
except ResultError as e:
    # The CLI reported a terminal error result (also yielded as the final
    # ResultMessage) and exited. Structured fields are on the exception.
    print(f"Run failed: {e.subtype=} {e.terminal_reason=} {e.api_error_status=}")
    print(e.result or e.errors)
except ProcessError as e:
    print(f"Process failed with exit code: {e.exit_code}")
except CLIJSONDecodeError as e:
    print(f"Failed to parse response: {e}")
```

See [src/claude_agent_sdk/\_errors.py](src/claude_agent_sdk/_errors.py) for all error types.

## Available Tools

See the [Claude Code documentation](https://code.claude.com/docs/en/settings#tools-available-to-claude) for a complete list of available tools.

## Examples

See [examples/quick_start.py](examples/quick_start.py) for a complete working example.

See [examples/streaming_mode.py](examples/streaming_mode.py) for comprehensive examples involving `ClaudeSDKClient`. You can even run interactive examples in IPython from [examples/streaming_mode_ipython.py](examples/streaming_mode_ipython.py).

## Migrating from Claude Code SDK

If you're upgrading from the Claude Code SDK (versions < 0.1.0), please see the [CHANGELOG.md](CHANGELOG.md#010) for details on breaking changes and new features, including:

- `ClaudeCodeOptions` → `ClaudeAgentOptions` rename
- Merged system prompt configuration
- Explicit settings control
- New programmatic subagents and session forking features

## Development

If you're contributing to this project, run the initial setup script to install git hooks:

```bash
./scripts/initial-setup.sh
```

This installs a pre-push hook that runs lint checks before pushing, matching the CI workflow. To skip the hook temporarily, use `git push --no-verify`.

### Building Wheels Locally

To build wheels with the bundled Claude Code CLI:

```bash
# Install build dependencies
pip install build twine

# Build wheel with bundled CLI
python scripts/build_wheel.py

# Build with specific version
python scripts/build_wheel.py --version 0.1.4

# Build with specific CLI version
python scripts/build_wheel.py --cli-version 2.0.0

# Clean bundled CLI after building
python scripts/build_wheel.py --clean

# Skip CLI download (use existing)
python scripts/build_wheel.py --skip-download
```

The build script:

1. Downloads Claude Code CLI for your platform
2. Bundles it in the wheel
3. Builds both wheel and source distribution
4. Checks the package with twine

See `python scripts/build_wheel.py --help` for all options.

### Release Workflow

The package is published to PyPI via the GitHub Actions workflow in `.github/workflows/publish.yml`. To create a new release:

1. **Trigger the workflow** manually from the Actions tab with two inputs:
   - `version`: The package version to publish (e.g., `0.1.5`)
   - `claude_code_version`: The Claude Code CLI version to bundle (e.g., `2.0.0` or `latest`)

2. **The workflow will**:
   - Build platform-specific wheels for macOS, Linux, and Windows
   - Bundle the specified Claude Code CLI version in each wheel
   - Build a source distribution
   - Publish all artifacts to PyPI
   - Create a release branch with version updates
   - Open a PR to main with:
     - Updated `pyproject.toml` version
     - Updated `src/claude_agent_sdk/_version.py`
     - Updated `src/claude_agent_sdk/_cli_version.py` with bundled CLI version
     - Auto-generated `CHANGELOG.md` entry

3. **Review and merge** the release PR to update main with the new version information

The workflow tracks both the package version and the bundled CLI version separately, allowing you to release a new package version with an updated CLI without code changes.

## License and terms

Use of this SDK is governed by Anthropic's [Commercial Terms of Service](https://www.anthropic.com/legal/commercial-terms), including when you use it to power products and services that you make available to your own customers and end users, except to the extent a specific component or dependency is covered by a different license as indicated in that component's LICENSE file.
