# Releasing

There are two ways to release the SDK: **automatic** (triggered by a CLI version bump) and **manual** (triggered via GitHub Actions UI).

Both flows call the same reusable `build-and-publish.yml` workflow, which builds platform-specific wheels on 5 OS targets, publishes to PyPI, updates version files, generates a changelog entry using Claude, pushes to `main`, and creates a git tag + GitHub Release.

**Wheel targets:**

| Runner | Platform tag |
|---|---|
| `ubuntu-latest` | `manylinux_2_17_x86_64` |
| `ubuntu-24.04-arm` | `manylinux_2_17_aarch64` |
| `macos-latest` | `macosx_11_0_arm64` |
| `macos-15-intel` | `macosx_11_0_x86_64` |
| `windows-latest` | `win_amd64` |

PRs that touch the build scripts, `pyproject.toml`, or the publish workflow trigger `build-wheel-check.yml`, which dry-runs the full build matrix and verifies each wheel contains the bundled CLI before merge.

PyPI rejects any file over this project's per-file limit of 250 MiB (raised from the default 100 MiB in [pypi/support#12263](https://github.com/pypi/support/issues/12263)). A wheel over that limit does not block the release: the publish job leaves it out, shows a warning on the run, and publishes the sdist and the other wheels. `pip install` on the platform that was left out gets the sdist, which has no bundled CLI, so the SDK there uses a separately installed Claude Code. The wheel stays in the run's build artifacts. The release still fails if the sdist or every wheel is over the limit.

PyPI also caps this project's total size at 150 GiB (raised from 50 GiB in [pypi/support#12262](https://github.com/pypi/support/issues/12262)). The publish job refuses a release, before uploading anything, if it would take the project past 95% of that.

## Versioning

The project tracks two separate version numbers:

- **SDK version** — in `pyproject.toml` and `src/claude_agent_sdk/_version.py`
- **Bundled CLI version** — in `src/claude_agent_sdk/_cli_version.py`

Both follow semver (`MAJOR.MINOR.PATCH`). Git tags use the format `vX.Y.Z`.

## Automatic Release (CLI Version Bump)

This is the most common release path. Every CLI version bump automatically produces a new SDK patch release.

**Flow:**

1. A commit with message `chore: bump bundled CLI version to X.Y.Z` is pushed to `main`, updating `_cli_version.py`.
2. The `Test` workflow runs on that push.
3. On successful completion, `auto-release.yml` fires via `workflow_run`.
4. It verifies the trigger commit message and that `_cli_version.py` changed.
5. It reads the current SDK version from `_version.py` and increments the patch number (e.g., `0.1.24` → `0.1.25`).
6. It calls `build-and-publish.yml`, which builds, publishes, pushes, tags, and creates a GitHub Release.

**Typical commit log after an auto-release:**
```
ccdf20a chore: bump bundled CLI version to 2.1.25
baf9bc3 chore: release v0.1.25
```

## Manual Release

Use this when you need to release with a specific version number (e.g., for minor/major bumps or non-CLI-bump changes).

**Flow:**

1. Go to [**Actions → Publish to PyPI**](https://github.com/anthropics/claude-agent-sdk-python/actions/workflows/publish.yml) and click **Run workflow**.
2. Enter the desired version (e.g., `0.2.0`, with no leading `v`).
3. The workflow runs the full test suite (Python 3.10–3.13) and lint checks.
4. On success, it calls `build-and-publish.yml`, which checks the version, then builds, publishes, pushes, tags, and creates a GitHub Release.

## Scripts

All release-related scripts live in `scripts/`:

| Script | Purpose |
|---|---|
| `update_version.py` | Updates SDK version in `pyproject.toml` and `_version.py` |
| `update_cli_version.py` | Updates CLI version in `_cli_version.py` |
| `build_wheel.py` | Downloads the CLI binary, builds the wheel, retags with platform-specific tags |
| `download_cli.py` | Downloads the Claude Code CLI binary for the current platform |

## Required Secrets

| Secret | Used For |
|---|---|
| `ANTHROPIC_API_KEY` | Changelog generation and e2e tests |
| `DEPLOY_KEY` | SSH key for direct pushes to `main` |

Publishing to PyPI needs no secret: it uses PyPI trusted publishing. The
`claude-agent-sdk` project on PyPI trusts `build-and-publish.yml`, the reusable
workflow whose `publish` job does the upload, in the `production` environment.
PyPI checks the workflow that runs the upload job, not the one that called it,
so `publish.yml` and `auto-release.yml` need no entry of their own. Renaming
`build-and-publish.yml`, or moving the upload to another workflow or out of the
`production` environment, needs the matching change on PyPI.
